# Champion Kit plugin for Claude Code

Commands and routines for Claude Code champions. Claude does the prep on your real repo, and you stay in charge of what gets used.

It builds on the public [Claude Code champion kit](https://code.claude.com/docs/en/champion-kit) and adds this kit's own steps of AI adoption and plays, which aren't part of the Claude Code docs. Run any command below, or ask in your own words and Claude picks the right one.

## Install

This plugin is listed in the `claude-plugins-official` marketplace.

### Claude desktop app

1. In the desktop app, open the **Code** tab and start a local session.
2. Click **+** next to the prompt box and select **Add plugins**. If the menu shows **Plugins**, select it, then **Browse plugins**.
3. Find `champion-kit`, select it, and choose a scope. Your user account is the usual choice.
4. Type `/champion-kit:` in the prompt box to see the commands.

### Terminal

```bash
claude plugin install champion-kit@claude-plugins-official
```

Or run `/plugin install champion-kit@claude-plugins-official` in a session, or browse for it in `/plugin > Discover`. Start a new session, then type `/champion-kit:`. To try a local copy without installing, run `claude --plugin-dir ./champion-kit`.

## Commands

Type a command with nothing after it, such as `/champion-kit:hackathon`. It says in one line what it will make, looks at your repo for sensible defaults, and then asks a few questions one at a time. Where there are a few clear choices, you pick from a short list. Say "go" to take the defaults. Reading your git history, issues, chat, or session transcripts, creating a calendar event, and writing any file still wait for your own yes. If you already know some answers, you can add them after the command, and it asks only for what's missing.

### Run a play

| Command | What it does |
| - | - |
| `/champion-kit:hackathon` | Plans a hack day from your real backlog, or as open-ended creative play with starter ideas |
| `/champion-kit:office-hours` | Sets up office hours, puts them on your calendar if your connector allows and you approve, builds the agenda, and writes up the answers |
| `/champion-kit:patterns` | Finds repeats worth turning into rules or skills, and good practices worth spreading |

### Bring people along

| Command | What it does |
| - | - |
| `/champion-kit:climb` | Works out which step a teammate, you, or your team is on, and what to try next |
| `/champion-kit:faq` | Turns repeat questions into an answer the team can find |

### Measure

| Command | What it does |
| - | - |
| `/champion-kit:maturity` | Scores your org on the steps of AI adoption with evidence, and writes a polished, shareable HTML report |

### Routines

`/champion-kit:routines` gives you ready-to-paste `/schedule` lines for a weekly patterns digest, a monthly stale guidance check, a weekly question digest, a quarterly maturity check, and a monthly lead update draft. Scheduled tasks are in research preview.

### Agent

`repo-scout` is a helper that `maturity`, `patterns`, `hackathon`, `climb`, and `faq` hand the reading to. It can only read files: it has no shell and no file-editing tools. It reads only the repo and the files you approved, such as a git history export or transcripts you chose to share, and reports only counts, citations, and words from fixed lists. The command drops a whole report if any value isn't in a safe form, never runs those values as commands, and shows you each finding to confirm before it's used.

## What it will and won't do

- It reads your repo and asks you questions. It adds no hooks and no MCP servers. Some commands can read through tools you already have, such as `git`, the `gh` CLI, or your connectors, and they're written to ask first. Exports go to a new temp folder outside the repo, and the command deletes the files it made when it's done.
- Its instructions say never to send a message to anyone. Notes and invites are drafts for you to edit and send. The one exception is the office hours calendar event: it's created only with your own calendar connector, only after you approve the exact event, and only with the people you name. Scheduled tasks run unattended in the cloud, so each line limits what it reports, makes no edits, and tells the session not to call connectors. Keep that wording, and remove every connector you can when you paste.
- Run it in Manual mode (`default`) or accept-edits mode. In those modes, Claude Code asks before `repo-scout` or any other tool reads a file outside your working directories, such as `~/.ssh`. Auto mode and bypass-permissions mode can skip that prompt, so don't use them with this plugin.
- Its instructions say to ask before writing a file, such as a `CLAUDE.md` line, a skill, or `ai-maturity-report.html`. In auto mode or accept-edits mode, Claude Code itself won't stop that write, so use Manual mode if you want a prompt for every write.
- It never ranks people. The maturity report covers teams. `/champion-kit:climb` helps one person pick a next step, and that stays between the two of you.
- Security and data questions go to whoever owns them on your side.

## Learn more

- [Champion kit](https://code.claude.com/docs/en/champion-kit)
- [Communications kit](https://code.claude.com/docs/en/communications-kit), for admins and leads
- [Plugins](https://code.claude.com/docs/en/plugins)
- [Scheduled tasks](https://code.claude.com/docs/en/routines)
